---
name: xlsx
description: "Use this skill any time a spreadsheet file is the primary input or output. This means any task where the user wants to: open, read, edit, or fix an existing .xlsx, .xlsm, .xltx, .csv, or .tsv file (e.g., adding columns, computing formulas, formatting, charting, cleaning messy data); create a new spreadsheet from scratch or from other data sources; or convert between tabular file formats. Trigger especially when the user references a spreadsheet file by name or path — even casually (like \"the xlsx in my downloads\") — and wants something done to it or produced from it. Also trigger for cleaning or restructuring messy tabular data files (malformed rows, misplaced headers, junk data) into proper spreadsheets. The deliverable must be a spreadsheet file. Do NOT trigger when the primary deliverable is a Word document, HTML report, standalone Python script, database pipeline, or Google Sheets API integration, even if tabular data is involved."
license: Complete terms in LICENSE.txt
---

# XLSX creation, editing, and analysis

| Task | Approach |
|---|---|
| **Create** or **edit** with formulas/formatting | `openpyxl` — see gotchas below |
| **Bulk data** in or out | `pandas` (`read_excel`, `to_excel`) |
| **Quick look** at a sheet | `markitdown file.xlsx` — `## SheetName` per sheet; reads `.xlsm` too. No cell coordinates, so don't plan edits from it |
| **Read** a model (formulas *and* values) | two `load_workbook` passes — see gotchas |

> `openpyxl`, `pandas`, and `markitdown` are preinstalled — do not run `pip install` first; write the script and import directly. Only if an import fails (or the `markitdown` command is missing): `pip install` the missing package.

> Script paths below are relative to this skill's directory.

## Requirements for every output

- **Professional font** (Arial, Times New Roman) throughout, unless the user says otherwise.
- **Zero formula errors.** Never ship while `recalc.py` reports `errors_found`; the one exception is under `not_computed` below. If you think an error predates you, prove it: load the *original* with `data_only=True` and look at that cell. An error you introduced looks exactly like one you inherited.
- **Use formulas, never hardcoded results.** Write `sheet['B10'] = '=SUM(B2:B9)'`, not the Python-computed total. The sheet must recalculate when its inputs change.
- **Follow the user's spec literally.** Exact tab names, exact column headers, and the formula they spelled out. A redesign that computes something else fails, however elegant.
- **Document every assumption and hardcoded number** where the reader will see it — a cell comment, or an adjacent cell at a table's end. Cite a real source when one exists (`Source: Company 10-K, FY2024, Page 45, Revenue Note, [SEC EDGAR URL]`); when the number came from the user, say so plainly.
- **A workbook *you create* for someone to fill in** needs a short legend naming which cells to edit, and one example row of realistic values showing the expected format. Never add such a row to a file you were asked to edit.
- **Editing an existing file: match its conventions exactly.** They override every guideline here. Find its designated input cells first — a distinct font color, fill, or shading marks them — write only there, and leave every existing formula untouched.

## Recalculate (mandatory whenever the file contains formulas)

openpyxl writes formulas as strings with **no cached values**. Until you recalculate, every
formula cell reads back as `None` to anything reading cached values — `pandas`,
`load_workbook(data_only=True)`, and most previewers.

```bash
python scripts/recalc.py output.xlsx [timeout_seconds]   # default 30
```

LibreOffice computes the formulas **on a copy**, only their values go into your file, and you get JSON:
`status` (`success` | `errors_found`), `total_formulas`, `total_errors`, and an
`error_summary` naming up to 100 cells per error type (`locations_truncated` says how many it
withheld — trust `total_errors`, not the length of the list). Fix what it names and run it
again. **JSON with an `error` key instead of a `status` means nothing was recalculated**, and
only that case exits non-zero — `errors_found` exits 0, so never treat a clean exit as a clean
workbook.

**A green recalc proves your formulas *evaluate*, not that they are *right*.** An off-by-one
range or a reference to the wrong row yields a clean, error-free file with wrong numbers.
Write 2–3 formulas first and check they pull the values you expect, before building out a grid.

**`not_computed` lists formulas LibreOffice cannot evaluate, even on `success`**: a function it lacks
(`_xlfn.XLOOKUP`, `_xlfn.LET`…) or a link to another workbook (`='[1]Returns Analysis'!$B$2`). They
keep what they held: after an openpyxl save, nothing until Excel opens it. For their numbers sooner,
read the original with `data_only=True`; keep the formulas. A sound formula depending on a listed one,
directly or not, reports `#NAME?` too: leave it and tell the user. A cell that tests one
(`IFERROR(B1,0)`) gets LibreOffice's fallback, and a kept value may be stale: say so. After editing
sheet XML, delete each changed formula's `<v>`: a mistake that keeps its value is listed, not reported.

## Choosing formulas that survive verification

LibreOffice implements fewer functions than Excel, and a formula it cannot evaluate has no value
until Excel opens the file.

- **Prefer Excel-2007-era functions** — `SUMIFS`, `INDEX`, `MATCH`, `IFERROR`, `SUMPRODUCT` — which need no prefix.
- **Six post-2007 functions work, but only with an `_xlfn.` prefix**, because openpyxl writes your formula into the XML verbatim and Excel stores post-2007 names prefixed (its UI hides the prefix): `_xlfn.TEXTJOIN`, `_xlfn.CONCAT`, `_xlfn.IFS`, `_xlfn.SWITCH`, `_xlfn.MAXIFS`, `_xlfn.MINIFS`. Written bare, each yields `#NAME?`.
- **Never use `XLOOKUP`, `XMATCH`, `SORT`, `FILTER`, `UNIQUE`, or `SEQUENCE`.** The runtime's LibreOffice cannot evaluate them, and one that can fills only the top-left cell of their result, since an openpyxl-written file has no spill metadata. Use `INDEX`/`MATCH` for lookups, and sort, filter, and de-duplicate in Python before writing the cells.
- A missing `)` is reported as `unbalanced brackets`. Too few arguments (`=ROUND(A1)`) is not: LibreOffice returns a value, and Excel may offer to repair the file.

## openpyxl gotchas

- **Reading a model takes two loads.** `data_only=True` yields cached values with the formulas gone; the default yields formula strings with no values. One pass cannot give you both.
- **`data_only=True` is destructive if you save.** That workbook has no formulas left, so saving replaces every one with a literal — permanently.
- **`data_only=True` on a file openpyxl just wrote returns `None` everywhere** — run `recalc.py` first. (A formula whose result is `""` also reads back as `None`.)
- **Merged cells: write the top-left anchor only.** Every other cell in the range is a `MergedCell` whose `.value` is read-only.
- **`.xlsm` loses its macros unless you pass `keep_vba=True`** to `load_workbook`.
- **A sheet name containing a space must be quoted** in a cross-sheet reference: `='Assumptions Inputs'!$B$5`. Unquoted, it evaluates to `#VALUE!`.
- **Saving an upload drops its text boxes, shapes and slicers.** First search `xl/drawings/` for `<xdr:sp ` (with the space) and look for an `xl/slicers/` part; if found, tell the user or edit the sheet XML directly.
- **Nothing mends a malformed workbook**: an unclosed quote in a number format (`'0.00 "USD'`), a defined name starting with `=`, or duplicate or empty table headers are saved as written, and Excel may offer to repair the file.
- **Partly bold or italic cell text is flattened** unless `load_workbook(rich_text=True)`; such a `.value` is then a `CellRichText`, not a `str`.
- **Every new formula needs its own `number_format`** (date, %, currency): nothing infers it, so a date shows as `45337` and 30% as `0.3`.
- **On every new chart set `chart.roundedCorners = False`, `.overlay = False` on its legend and on each title you gave it (`chart.legend`, `chart.title`, `chart.x_axis.title`…), and, if it has axes (not pie or doughnut), `chart.x_axis.delete = False` and `chart.y_axis.delete = False`**, or Excel may draw the title or legend over the plot, round the frame, or draw no axes.
- **With a `DateAxis`, set `chart.y_axis.crossAx = 500`**, or Excel may offer to repair the file.

## Financial models

Unless the user says otherwise, or the existing file already does something else.

**Color:** blue text (`0,0,255`) for hardcoded inputs and scenario levers · black for formulas ·
green (`0,128,0`) for links to another sheet · red (`255,0,0`) for links to another file ·
yellow fill (`255,255,0`) for key assumptions and cells the user should fill in.

**Numbers:** currency `$#,##0`, with the unit named in the header (`Revenue ($mm)`) · zeros
render as `-`, including in percentages (`$#,##0;($#,##0);-`) · negatives in parentheses ·
percentages `0.0%`, **stored as fractions** (`0.15` renders `15.0%`; storing `15` renders
`1500.0%`) · valuation multiples `0.0x` · years as text (`"2024"`, never `2,024`).

**Structure:** every assumption in its own labeled cell, referenced by the formulas that use it
(`=B5*(1+$B$6)`, never `=B5*1.05`) · formulas consistent across every projection period, since a
lone edited cell mid-row is the commonest silent error · guard denominators that can be zero.

## Dependencies

`openpyxl`, `pandas`, `markitdown` (pip, preinstalled — install only if an import fails or the command is missing) · LibreOffice (`soffice`, auto-configured for sandboxed environments via `scripts/office/soffice.py`)
